# PR checklist
1. `pnpm lint && pnpm test` is green locally.
2. New behaviour has a test that fails without the change.
3. The PR description says why, not just what.
